Loading

Connecting your tools

Lesson 815 min
In this lessonBy the end, you’ll be able to
  • Explain what connectors are and why they matter for your work with Claude
  • Navigate the connectors directory and set up your first connection
  • Use connected tools effectively in your conversations with Claude

What are connectors?

Most of what you work on lives outside the conversation: the spreadsheet with this quarter's numbers, the email thread where a decision was made, the project tracker with your team's deadlines. Connectors let Claude reach the tools that hold that work, so you can ask about the real file or thread instead of pasting in a copy. Once a tool is connected, Claude can search it, read from it, and, where the connector allows, take actions in it on your behalf. Connecting a tool usually takes a sign-in and a permissions check. You can disconnect a tool at any time.

Key takeaways

  • Connectors transform Claude from an assistant into an informed collaborator by giving Claude access to the same tools, data, and context that you use every day. Instead of starting every conversation from scratch, Claude can work directly with your actual information.
  • Connectors allow Claude to read information and perform actions on your behalf. Depending on the connector and permissions you grant, Claude can search your files, retrieve documents, analyze data, create new content, update records, and execute tasks across your connected applications—all from within your conversation.
  • The Model Context Protocol (MCP) powers connectors. Think of MCP like USB-C for AI—a universal standard that allows Claude to connect to many different applications through a single, consistent interface. This open standard means developers can build connectors for any tool, and those connectors work seamlessly with Claude.
  • There are two types of connectors: web connectors and desktop extensions. Web connectors link Claude to cloud services like Google Drive, Notion, Slack, and Asana. Desktop extensions run locally on your computer through the Claude Desktop app, giving Claude access to local files and native applications.

Finding and connecting tools

Loading

Anthropic maintains a directory of connectors that you can search and filter by category or type. It includes both kinds of connectors:

  • Web connectors: Cloud services and applications (Gmail, Notion, Slack, Asana, Linear, Stripe, and many more)
  • Desktop extensions: Local tools that run on your computer through the Claude Desktop app

Not sure which kind you need? It depends on where your work lives. In most cases, use a desktop extension for local files and tools on your computer, and a web connector for a service hosted on the internet, like Notion or Slack.

The directory lists connectors rather than individual applications, so one entry can cover several related tools. The Atlassian connector, for example, reaches both Jira and Confluence, so look for Atlassian rather than either app by name. If a tool you need doesn't have its own entry, you may be able to add it as a custom connector instead.

You can also browse connectors from inside Claude: open Customize > Connectors from the left sidebar, or click the + button in the lower left of the chat window, then select Connectors.

Setting up a web connector

Here's how to connect a cloud service:

  1. Find the connector: Open the connector directory, or click + > Connectors in any chat
  2. Click Connect: Select the connector you want to add. On Team and Enterprise plans, an organization Owner needs to add that connector for your organization first
  3. Authenticate: You'll be redirected to the service's login page. Sign in with your existing credentials
  4. Grant permissions: Review the specific permissions Claude is requesting, then authorize access
  5. Test the connection: Return to Claude and try a simple request, like "Can you access my [tool name]?"

Once connected, Claude can search, read, and in some cases take actions within that service—depending on the permissions you've granted.

Desktop extensions

Desktop extensions require the Claude Desktop app rather than the web interface. These extensions let Claude interact with local applications, your file system, and native features on macOS or Windows.

Some desktop extensions include:

  • Local file access for reading and organizing documents
  • Browser control for automated web tasks
  • Native application integration for working with desktop apps on your computer

To install a desktop extension:

  1. Download and install the Claude Desktop app
  2. Open the app and navigate to Settings > Extensions
  3. Browse available extensions and click Install
  4. Follow any additional setup steps specific to that extension

Using connectors in your work

Once you've connected your tools, Claude considers them when responding to your requests. Here are some practical ways to use connected tools:

Project management (Asana, Linear, Jira)

  • “What are my highest priority tasks due this week?”
  • “Create a new task for reviewing the Q4 budget proposal”
  • “Summarize the status of our product launch project”

Communication (Slack, Gmail)

  • “Find the email thread where we discussed the vendor contract”
  • “Draft a reply to the latest message in the #marketing channel”
  • “What did the team decide about the timeline in yesterday's discussion?”

Documentation (Notion, Google Drive, Confluence)

  • “Search our documentation for our brand voice guidelines”
  • “Summarize the meeting notes from last week's product review”
  • “What does our style guide say about using contractions?”

Business tools (Stripe, PayPal, HubSpot)

  • “Show me revenue trends for the past quarter”
  • “What's the status of the Acme Corp opportunity?”
  • “List recent transactions over $1,000”

Security and permissions

When you connect Claude to external services, you're granting it access to read—and sometimes modify—data within those services. Here are some important considerations:

  • Scoped access: Permissions are specific to what the connector needs and you can toggle individual permissions on and off within each application's menu.
  • Claude sees what you see: Claude can only access data you have access to. Connecting your work email doesn't give Claude access to your CEO's inbox—only your own.
  • Revocable at any time: You can disconnect a service in Customize > Connectors or through the third-party service's security settings. Just as with Skills, you can also find or build custom connectors. Exercise the same caution: only install connectors from trusted sources.

Lesson reflection

Before moving on, consider:

  • Which of your daily work tools would be most valuable to connect to Claude?
  • What tasks currently require you to copy and paste information that connectors could handle automatically?
  • Are there workflows where combining data from multiple connected sources would save you significant time?

What's next

In the next lesson, you'll learn about Enterprise Search—a specialized feature for Claude for Work users that connects Claude to your organization's knowledge sources with custom prompts optimized for your company's context.

For more information on connectors and the Model Context Protocol, visit the Anthropic Help Center or explore the connector directory.