Loading

Creating with artifacts

Lesson 610 min
In this lessonBy the end, you’ll be able to
  • Explain what artifacts are and where your outputs live
  • Create designs, decks, and living documents as artifacts (on paid plans)
  • Edit an artifact directly, with a comment, or by asking in the conversation
  • Share an artifact and control who can see and edit it

What are artifacts?

Artifacts are the outputs you create with Claude: a document, a deck, a design, a dashboard, a prototype. Instead of getting a long block of code or text buried in the chat, you see the real thing take shape in a dedicated window alongside your conversation, ready to use and refine.

Claude creates an artifact when you ask for something that stands on its own — something you'll want to edit, reuse, or share rather than just read once. If you want to ensure Claude creates an artifact, just say so: "Create this as an artifact."

On paid plans, an artifact isn't tied to the conversation that created it: everything you make is saved in the Artifacts tab, so you can come back to it later, keep editing it, and share it with others. Think of the conversation as where you create, and the Artifacts tab as where your outputs live. (On the Free plan, an artifact stays with the conversation that created it.)

Designs, decks, and living documents

Claude has a dedicated way to make each of the most common work deliverables:

  • Claude Design creates visual work — landing pages, one-pagers, product mockups, interface prototypes. You can bring in your design system so drafts come back in your brand, and edit directly on the canvas: drag, resize, and align anything.
  • Claude Slides creates presentations. Share the notes, report, or conversation you already have, and Claude outlines, writes, and lays out every slide. You can edit any slide directly, add your own images, and present without leaving Claude — or export to PowerPoint or PDF when you're ready.
  • Claude Docs creates living documents — rich-text pages you and Claude write together. Claude drafts in front of you, asks clarifying questions, and explains its choices in comments. You and your colleagues can edit the same doc at the same time, and changes save as you go. Claude can also pull data from your connected tools into charts and diagrams right in the page — a snapshot, not a live feed; ask Claude to refresh it when you need the latest. Export to Google Docs or as a .docx file anytime.

These work together in one conversation, and you can ask for one from another: "turn this doc into a deck," or "make a one-pager from this deck."

Artifacts on every plan

Not everything needs Claude Design, Claude Slides, or Claude Docs. Ask for a dashboard of your team's numbers, a tracker you update each week, a flowchart of your onboarding process, an interactive page, or working code, and Claude builds it as an artifact right in the conversation — on every plan, including Free.

Artifacts are different from Claude's file creation, which produces downloadable Word documents, Excel spreadsheets, PowerPoint presentations, and PDF files. The practical difference: an artifact opens and updates right in Claude and is shared by link, while file creation hands you a file to download and open in other apps.

Creating your first artifact

Creating an artifact is as simple as having a conversation. Describe what you want in any conversation with Claude (the composer's Output menu lets you pick a design, slides, or a doc), or start from the Artifacts tab, where you can pick a design, a deck, or a doc and describe what you need.

For example, you might say (the first three assume your plan — and on Team and Enterprise, your admin — has the design, deck, and doc experiences turned on):

  • “Turn these meeting notes into a five-slide deck for my team meeting”Creates a deck you can edit slide by slide and present.
  • “Draft a one-page project brief for the onboarding revamp as a doc I can share with the team”Creates a living doc your team can edit with you.
  • “Design a landing page for a productivity app with a hero section and feature list”Creates a design on an editable canvas.
  • “Build an interactive dashboard that lets me input monthly expenses and see a breakdown”Creates an interactive dashboard — available on any plan.

When the artifact appears, you can copy it or download it — and keep going: everything stays editable.

Whatever you ask for, Claude uses the context it already has — the files you've shared, the conversation so far, your project knowledge, and your connected tools — so you don't have to feed it everything. If you've just worked through an analysis together, the deck starts from that thinking.

Working on an artifact

Once an artifact exists, you have three ways to change it — and you can mix them freely (editing directly and commenting are part of the design, deck, and doc experiences):

  • Edit it directly. Type straight into a doc, edit any slide, or drag and resize elements on a design canvas. Your edits and Claude's can land side by side.
  • Comment for Claude. Leave a comment on the exact element, slide, or passage you want changed, and Claude makes the change there. In a doc, @-mention Claude in a comment and it replies explaining what it changed and why.
  • Just ask. Keep talking in the conversation and Claude takes the next pass on the artifact, showing you every change it makes.

Fixing a typo or nudging a logo yourself means you don't have to describe the change and wait for a rewrite. One note on where this happens: editing directly, commenting, and changing sharing happen on desktop or web — on mobile, you can ask for an artifact in any conversation and open it full screen in the Artifacts tab.

Sharing your work

Your artifacts are private until you share them. For designs, decks, and docs, add people by name or email and choose what each person can do — view, comment, or edit (docs offer view and edit) — or share a link with everyone in your organization. Anyone you share with needs a Claude account to open the artifact.

  • On Pro and Max plans, you choose between keeping an artifact to yourself or sharing it with anyone who has the link — and you can publish a design or a deck as a public artifact. Only the artifact becomes public — your conversation stays private.
  • On Team and Enterprise plans, links stay inside your organization by default. Sharing outside the organization ("anyone with the link") is available only after an Owner or Primary Owner turns on External sharing in Organization settings > Artifacts.
  • On the Free plan, you can copy your work, download it, or publish it so anyone with the link can view it.

When the work needs to leave Claude, export it. Artifacts export to files that match what you've made: a deck to .pptx or .pdf, a design to .pptx, .pdf, or .html, a doc to Google Docs or .docx. You can also copy or download any artifact directly from the artifact window.

Tips for getting the most from artifacts

Ask for the deliverable, not just the content. "Summarize our Q3 results" gets you a chat reply; "turn our Q3 results into a one-page doc for the leadership team" gets you an artifact you can share and keep working on.

Be specific about what you want. "Build a budget tracker" is good, but "Build a monthly budget tracker where I can input expenses by category, see a pie chart breakdown, and get a warning when I'm over budget" is better.

Describe the end user. Telling Claude who will use the artifact helps it make appropriate design choices. "This flowchart is for new employees" leads to different results than "This flowchart is for the engineering team."

Build on work you've already done. The best artifacts come at the end of a conversation, when Claude already understands the problem.

Refresh data when you need it current. Charts and diagrams embedded in a doc don't update on their own — when you want the latest numbers, ask Claude to pull fresh data from your connected tools and update the chart.

Lesson reflection

Before moving on, consider:

  • What's the deliverable you most often build by hand — a status doc, a team deck, a one-pager — that could start as an artifact instead?
  • What recurring work could benefit from having an interactive artifact you can reuse?
  • Who would you share your next piece of work with, and what should they be able to do — view it, comment on it, or edit it with you?

What's next

In the next lesson, you'll learn about Skills — reusable instruction sets that teach Claude specialized workflows.