Loading

Introduction to projects

Lesson 515 min
In this lessonBy the end, you’ll be able to
  • Explain what projects are and when to use them
  • Create a new project with a name, description, and visibility settings
  • Add documents and files to your project's knowledge base
  • Write effective project instructions to guide Claude's behavior
  • Share projects with teammates (for Claude for Work (Team and Enterprise plan) users)

Video

Loading

Introduction to projects

What are projects and how do they improve working with Claude? With projects, Claude users can create self-contained environments with their own chat histories, specific knowledge bases, and customized settings. We are going to provide an overview of projects, what they are used for, how to create them, and some advanced features.

Let's talk about a few of the key features of projects. Project knowledge enhances Claude's understanding by allowing you to upload relevant documents within each project. Every time you chat with Claude inside of a project, this knowledge is automatically considered alongside your prompt. This contextual information enables Claude to deliver more informed, project-specific responses that align with your team's goals, terminology, and background.

Projects can handle much more content without running into limits. Projects with lots of information are automatically processed using retrieval-augmented generation, enabling Claude to use more context to help you.

When setting up a project, you can define project instructions for each project to further tailor Claude's responses. Like context, these are considered every time you chat with Claude. It's a good space to guide the way Claude responds. For example, you can ask Claude to use a more formal tone, or answer questions from a specific perspective, targeting a specific industry.

If you're on a Claude for Work plan, you can share projects with other members of your organization, enabling powerful collaboration and knowledge sharing capabilities. For example, a brand team can create a project with voice and tone guidelines that helps anyone at their company write like a marketer.

Okay, let's get started by creating your first project in three simple steps. Click New Project and give it a name. Next, describe your project and what you are hoping to achieve. Like, I would like to make brand guidelines to write a series of case study blogs for my flower business. Click Create Project.

To the right of the project title, you see a few menu items. You can star this project for quicker access and edit project details and archive or delete the project. Provide Claude with relevant instructions and information for the chats within the project. This will work alongside user preferences and the selected style.

Choose visibility for your project. You can choose private for personal use or public for team collaboration. From here, provide project instructions and information for the chats within the project. This will work alongside the user preferences and the selected style.

Click on instructions to define how Claude should respond. Within this space, you can specify tone, expertise level, response style, and desired outcomes, or simply give more context on what you're trying to achieve with this project. For instance, when providing the brand guidelines, explain the thought process and highlight tone and brand application. Once done providing instructions, click Save Instructions. This will apply to every chat in the project.

You'll find the files menu on the right side of your project's main page. Anything you upload to this space will be used across all of your chats within this project. Click on the plus button to add content to the project. You can upload PDFs, documents, CSVs, text files, or connect to Google Drive. Now Claude can instantly reference this content in any conversation. Claude will process this information and use it as context in your chats within the project.

For example, if you are working on creating new brand guidelines for a specific client, you can upload their existing branded materials, and Claude will reference that file in its response. Note that context is not shared across disparate chats within a project unless the information is added into the project knowledge base.

Sometimes your project knowledge will approach the context window limit. Claude will automatically enable RAG mode to expand your project's capacity.

Once your project is set up, you can initiate chats with Claude within the project. You can learn more about best practices for chatting with Claude by reviewing one of our other videos. You can make chats public so teammates can view and build onto your work.

There are three permission levels that control who can do what in your projects. Can view members can view project contents, access knowledge, and chat, but can't make changes. Think read-only access with discussion rights. Can edit members have full collaboration power. They can modify instructions, update knowledge, manage members, and actively contribute to the project. Project creators control everything. Plus, they decide who sees the project. They can share with specific people or make private projects visible to the entire organization. The right permissions keep your project secure while enabling smooth collaboration, so pick the options that work best for your team.

Here are some of Claude's collaboration features. Check out the Shared with Me tab to easily find projects that others have shared with you. You will receive email notifications when someone shares a project with you. And project creators can modify permissions or remove access as needed. Multiple members can contribute documents, create chats, and work together within the same project environment, making projects ideal for team collaboration.

Sometimes you need to use content without adding it to your project's knowledge base. No problem. Simply upload it during the conversation and it stays separate from your project knowledge. It's a perfect way to share context or examples without cluttering the knowledge base.

Here are some examples of projects you can create. You can create a new product for market, like managing the development process of a new product from ideation to launch, like an eco-friendly water bottle. Useful for keeping all product related information in one place, using Claude for creative ideation, and tracking the evolution of the product design. Claude can streamline the content creation process by generating content ideas, providing writing assistance, and maintaining consistency across platforms.

You can design and develop an educational course like Anthropic's AI Fluency coursework. In projects, you can organize course materials, use Claude to help explain complex concepts, and iteratively improve the course content.

You can create a project to track, analyze, and plan personal finances for your personal financial goals and budget. Keeping all financial information in one secure place, Claude can analyze spending patterns and help with financial calculations and planning.

Or you can plan and manage a home renovation, like updating a kitchen space. Centralize all project information, use Claude to help with the design idea and budget calculations, and keep track of all decisions and communications.

These examples demonstrate the flexibility of what can be done with projects in Claude. Whether you're working on professional tasks, personal goals, or collaborative efforts, projects can help you organize information, generate ideas, and streamline your work process. Remember, you can customize each project to fit your specific needs and workflow. For more information on getting started with projects, check out our Help Center article.

The "selected style" this video mentions came from the "Use style" menu, which has since been deprecated. Skills, covered later in this course, now do that job. The video also shows an earlier project page: you now pin a project instead of starring it, and you should follow the steps below where they differ from the video.

Key takeaways

  • Projects are self-contained workspaces with their own memory, chat histories, knowledge bases, and customized instructions. Think of them as dedicated environments for specific work streams.
  • Project knowledge enhances Claude's understanding by letting you upload relevant documents that Claude references across all chats within that project. No more re-uploading the same files each time.
  • Project instructions guide Claude's behavior—you can specify tone, expertise level, response style, and more. These instructions apply to every conversation within the project.
  • Projects scale automatically. When your knowledge base approaches context limits, Claude switches to searching your project knowledge and pulling in only what's relevant, expanding capacity by up to 10x while maintaining response quality.
  • For Claude for Work users, projects enable collaboration. Share projects with teammates so everyone benefits from the same context, instructions, and accumulated knowledge.

What are Projects?

Projects are ideal for storing knowledge Claude should reference, organizing related chats around a specific topic or work area, and collaborating with team members who need access to the same shared context.

When to use Projects

Projects are particularly valuable when you're working on something ongoing—not just a one-off question. Consider creating a project when you have a workflow with:

  • Reference materials you'll use repeatedly (meeting notes, survey results, reports, historical data, etc.)
  • Consistent requirements for how Claude should respond (always use formal language, always cite sources, always follow our template)
  • Team collaboration needs where multiple people should work from the same foundation

Creating your first project

Setting up a project takes just a few minutes. Here's how to get started:

Step 1: Set up your project

  1. Hover over the left sidebar and click "Projects," or go straight to your projects page
  2. Click "+ New Project" in the upper right corner
  3. Give your project a descriptive name (e.g., "Q4 Marketing Campaign" or "Product Documentation")
  4. Add a brief description of what you're working on. While Claude doesn't see this description directly, it helps you and your teammates understand the project's purpose.
  5. Choose your visibility settings: keep it private or share with your organization (for Claude for Work users)

Step 2: Add project instructions

Project instructions tell Claude how to behave across all conversations in this project. Click "Add" or "+" next to "Instructions" to open the instructions panel.

Good project instructions typically include:

  • Context about what you're working on: "This project is for creating marketing content for our B2B software product."
  • Process instructions: "First consider a blog structure that will entice this audience, then write the draft."
  • Tone and style preferences: "Use a professional but conversational tone. Avoid jargon when possible."
  • Specific requirements: "Always include a call-to-action at the end of marketing copy."

Once you've written your instructions, click "Save instructions." These will apply to every chat in this project and work alongside any user preferences you've set.

You can also use project instructions to automate workflows — for example, "When I upload a meeting transcript, create a structured summary using this template." Think of instructions as programming Claude's behavior for this project.

Step 3: Build your knowledge base

Your project's knowledge base is where you upload documents that Claude should reference. You'll find it on the right side of your project's main page, under "Context" or "Files."

Click "Add" or "+" there to add content. You can upload various file types including PDF, DOCX, CSV, TXT, HTML, and more. You can add Google Drive files from this menu once you've connected Drive, and only in private projects. The "Connecting your tools" lesson shows how to connect a service like Drive. On Team and Enterprise plans, an Owner has to enable it first.

What to upload:

  • Reference documents (brand guidelines, style guides, templates)
  • Background materials (research reports, meeting notes, requirements docs)
  • Examples of work you want Claude to emulate
  • Technical documentation or specifications

How projects handle large knowledge bases

You might wonder what happens when you upload a lot of content. Projects automatically scale to handle large amounts through a process called Retrieval Augmented Generation (RAG). At a high level, this means that Claude can automatically find and use the most relevant parts of your uploaded documents when answering, without you needing to tell it which file to look at.

When your project knowledge approaches the context window limit, Claude stops loading everything at once and instead searches your project's files, retrieving only what's relevant to your question. This expands your project's capacity by up to 10x while maintaining response quality.

You may see a visual indicator when your project is RAG-enabled, but the experience should feel the same: you can still upload documents, chat with Claude, and get context-aware responses.

Working within your project

Once your project is set up, you can start chatting with Claude. Each conversation within the project automatically has access to your knowledge base and follows your project instructions.

Collaboration features

For users on Claude for Work (Team and Enterprise) plans, projects become even more powerful through collaboration features.

Permission levels

A shared project has three permission levels:

  1. Can view: Members can see project contents, access knowledge, and chat—but can't make changes. Think of this as read-only access with discussion rights.
  2. Can edit: Members have full collaboration power. They can modify instructions, update knowledge, manage other members, and actively contribute to the project.
  3. Owner: Project creators control everything, including who sees the project. They can share with specific people or make projects visible to the entire organization.

Sharing your project

To share a project:

  • Open the project you want to share
  • Click the "Share" button to the right of the project name
  • Add individual members using their name or email, or copy and paste a list of email addresses for bulk sharing (in this case, the project will show up in their "Shared with you" section)
  • Or, share with "Everyone at [your organization]" to make your project discoverable in the "Organization" tab

Team members will receive email notifications when you share a project with them, and they can find shared projects in their "Shared with you" tab.

Example projects to inspire you

Not sure where to start? Here are some common project types across different functions:

  • Q4 product launch: Upload your product specs, competitive analysis, and messaging brainstorming notes. Claude will have this context top of mind for any inquiry or document draft.
  • Research support: Centralize your competitive review, user research data, and customer feedback. Claude can help you synthesize sources, draft reports, and maintain consistency across recommendations.
  • Client account hub: Keep your client's brand guidelines, past deliverables, and communication history in one place. Set instructions so Claude matches their tone and references their specific context when creating proposals or reports.
  • Event planning workspace: Upload venue contracts, speaker bios, and attendee data. Claude can help generate run-of-show documents, attendee communications, and post-event reports that stay consistent with your event's theme.
  • Job description generator: Gather past job descriptions, team charters, and internal headcount request docs. Work with Claude to draft job descriptions that reflect your team's actual work and culture.

Best practices for projects

To get the most out of projects:

  • Start focused, then expand. Begin with a specific use case rather than trying to create one project for everything. You can always add more content as you go.
  • Keep your knowledge base current. Outdated documents can lead to outdated responses. Review and update your project knowledge periodically.
  • Write clear instructions. Be specific about what you want. Vague instructions lead to inconsistent results.
  • Name your documents descriptively. Choose "Q4-2025-Sales-Report.pdf" over "report.pdf" and keep related files in the same project, which helps Claude draw connections between them.
  • Reference documents by name. When asking questions, you can mention specific documents to help Claude focus its search: "Based on our Q3 report, what were the top customer concerns?"

Lesson reflection

Before moving on, consider:

  • What ongoing work could benefit from having a dedicated project with persistent context?
  • What documents do you expect you'll be re-uploading or re-explaining to Claude on a regular basis?
  • If you're on a team, are there projects that would benefit from shared knowledge and instructions?

What's next

In the next lesson, we'll learn about artifacts — the designs, decks, documents, and interactive pages Claude builds with you, saved so you can keep editing and sharing them.

For more information on getting started with projects, visit the Anthropic Help Center.