Loading

Orientation

Lesson5 min
In this lessonBy the end, you’ll be able to
  • Explain how this course can help you do more with Claude.
  • Set a goal for what you want to do with Claude.

Where do you start with Claude?

When you open Claude, you see an empty box. You could type almost anything, so what do you say? And then there are all those other... things you keep hearing about: connectors, artifacts, projects, skills. What are they, and what do they do?

Whatever brought you here, Claude 101 can help you answer those questions: you'll learn what Claude is and how to collaborate with it effectively on the goals that matter to you.

Watch a short welcome from Anthropic's education team.

Loading

Welcome to Claude 101 · 3 min

Think about all the plates you have spinning right now. At work, maybe you’re leading a project whose scope keeps growing, and you still have to get through today’s inbox. At home, maybe you’re planning a cross-country move, and you still have to figure out dinner tonight. Your plates might look different, but I bet the feeling is familiar. You care about all of it, big and small, and you want to do it well.

And if you’re here, you’re probably curious about how AI could help. Maybe you’ve never tried it, but a friend showed you something they made, and you want to know how they did it. Maybe you’re just getting started, and you want to know how it can help you with your work. Or maybe you’ve used Claude for a while, and you have the feeling you’re only scratching the surface. Wherever you’re starting from, you’re in the right place.

Welcome to Claude 101. I’m Kyra, and I’m on the education team at Anthropic, the company that makes Claude. Claude is an AI assistant you chat with that helps you do your best work. Claude can be a collaborator to support you on the things you care about.

Take that project at work. With Claude, you can pull in data from the tools your team uses so you can see what to prioritize and narrow the scope. You can create visualizations to work through the parts that just aren’t clicking. Or you can come back to different pieces of the project, picking up right where you left off, and build your new ideas into something you’re proud to share.

And that’s just one of your plates. You can bring Claude the others, too. Sorting out what matters in today’s inbox. Building a timeline for that cross-country move. Or planning a week of dinners that will satisfy a household full of picky eaters. Or something else entirely, like getting personalized help with a challenging class you’re trying to ace. Or finding a business idea to finally get that dream in motion.

Collaborating with Claude to do your best work is something you can learn. And that’s what Claude 101 is all about.

To help you get there, every lesson has a video that brings the concepts to life and a written lesson to continue to work through the ideas. And here’s my favorite part. When you’re signed in, you can work with Claude right on the lesson page to help you get more out of what you’re learning. You’ll be learning about Claude by working with Claude. So from the very first lesson, you’ll see for yourself what it can do.

By the end of the course, you’ll understand what Claude is, what it can do, and how to work with it, whether that’s directly in Claude or in the tools you already use. So when you look back at all those plates you have spinning, you’ll know which ones to bring to Claude and how to collaborate with it to do your best work.

Finally, a word of advice. Take this at your own pace. You can always go through the course in one sitting. But feel free to take your time. Let an idea sink in. Try it on your own work. Ask Claude about it. Then move on when you’re ready. And with that, let’s get started.

Here's what to keep in mind from the video as you start the course:

  • Claude is an AI assistant that can collaborate with you on what you care about, at work and at home.
  • You can learn to collaborate better with Claude, whether you're new to AI or already use it.
  • Each lesson gives you a video and a written lesson, with Claude on the page to help you work through the ideas (when you're signed in).
  • You can go through the course at your own pace.

What do you want Claude's help with?

It's easier to fill that empty box when you know what you want to do.

What's next

You now know how this course can help you do more with Claude. To get there, the next lesson shows you what Claude is and what it means to collaborate with it.