Loading

Other ways to work with Claude

Lesson 1215 min
In this lessonBy the end, you’ll be able to
  • Understand when to use Claude Code, Claude Tag, Claude Design, Claude for Microsoft 365, and Claude in Chrome

As we mentioned at the start of this course, Claude is an intelligence. Claude.ai is just one way of working with it.

Claude is also available in several specialized tools designed to meet you where you already work. This lesson introduces additional ways to work with Claude, each tailored to specific workflows and use cases.

Claude Code

Loading

Claude Code

SummaryTranscript

Claude Code is an agentic coding tool that works where you work — in your terminal, IDE, browser, or even in Slack. It understands your codebase, executes commands, and handles entire development workflows through natural language.

When to use Claude Code:

  • You want to build features by describing what you need in plain English, and have Claude write the code, run tests, and create commits
  • You need to debug issues by pasting error messages and having Claude analyze your codebase to identify and fix problems
  • You're navigating an unfamiliar codebase and want to ask questions about how different parts work together
  • You want to automate tedious tasks like fixing lint errors, resolving merge conflicts, or writing release notes
  • You prefer working in your terminal alongside your existing IDE and development tools rather than switching to a separate interface

Claude Tag

Loading

Claude Tag

SummaryTranscript

Claude Tag brings Claude directly into Slack, allowing you to get help in channels and threads or bring Slack context into your Claude conversations — just tag Claude in any thread.

When to use Claude Tag:

  • You want to draft responses to messages, summarize lengthy threads, or break down complex discussions without leaving Slack
  • You need to prepare for meetings by having Claude pull together relevant conversations and shared documents from your workspace
  • You're onboarding to a new team and want help understanding ongoing projects by reviewing channel history
  • You want to hand off coding tasks directly from a bug report or feature discussion—just tag Claude and it can spin up a Claude Code session using the surrounding context
  • You need to quickly get answers about industry trends, technical concepts, or company information during a conversation

Claude Design

Claude Design turns ideas into working interfaces. Describe what you want in plain language — or start from a sketch or screenshot — and Claude builds an interactive prototype as an artifact you can edit directly, share with your team, or hand to Claude Code to build. It works inside any conversation with Claude and in the Artifacts tab, and it's also available as a dedicated space at claude.ai/design.

When to use Claude Design:

  • You want to go from a written brief, sketch, or reference screenshot to a working UI prototype without writing code
  • You're exploring design directions and want to generate and compare several variations quickly
  • You need to iterate on layout, copy, or interactions without editing markup — on the canvas, with a comment, or by asking (the "Creating with artifacts" lesson covers the mechanics)
  • You want a prototype that uses your team's design system, so what you hand off matches what engineering will build

Claude for Excel

Loading

Claude for Excel

SummaryTranscript

Claude for Excel brings Claude directly into Microsoft Excel through a sidebar, allowing you to analyze, understand, and modify spreadsheets through conversation.

When to use Claude for Excel:

  • You're working with a complex multi-tab workbook and want to understand how specific formulas or calculation flows work across sheets
  • You need to update assumptions or inputs across your model while preserving formula dependencies and relationships
  • You're debugging spreadsheet errors like #REF!, #VALUE!, or circular references and want Claude to trace them to their source and suggest fixes
  • You want to create new spreadsheets or populate existing templates with data while maintaining proper formula structure
  • You need to quickly build pivot tables or charts to visualize your data

Claude for PowerPoint

Claude for PowerPoint brings Claude into Microsoft PowerPoint as a sidebar, so you can draft, edit, and restructure presentations through conversation while keeping your existing template and brand styling intact.

When to use Claude for PowerPoint:

  • You want to turn an outline, document, or set of notes into a first-draft slide deck without building each slide by hand
  • You need to rewrite or tighten slide copy — shortening bullets, adding speaker notes, or adjusting tone for a specific audience
  • You're restructuring an existing deck and want help reordering sections, splitting dense slides, or merging overlapping ones
  • You want consistent formatting applied across the deck — titles, bullet styles, and layouts — without manually fixing each slide
  • You'd like quick visual suggestions for a slide, such as which layout or chart type best fits the point you're making

Claude for Word

Claude for Word brings Claude into Microsoft Word as a sidebar, so you can draft, revise, and restructure the document you have open — working with tracked changes and comments, and pulling context from connected sources to ground what you write.

When to use Claude for Word:

  • You want to turn an outline or rough notes into a structured first draft in your team's template
  • You need to revise a section — tighten the writing, adjust the tone for a specific reader, or rework the structure — without leaving the document
  • You're responding to reviewer comments and tracked changes and want help working through them in place
  • You want the draft grounded in source material you've connected, so claims in the document trace back to where they came from

Claude for Outlook

Claude for Outlook brings Claude into your inbox as a sidebar, so you can triage mail, draft replies with context from related threads and your calendar, and turn a long email chain into a clear summary or a set of next steps.

Claude in Chrome

Loading

Claude in Chrome

SummaryTranscript

Claude in Chrome is a browser extension that adds Claude as a sidebar in Google Chrome. It can observe what you're working on and take actions directly within your browser.

When to use Claude in Chrome:

  • You want to summarize articles, research papers, or web pages while browsing
  • You need help drafting email responses or managing your inbox
  • You're filling out repetitive forms and want to automate the process
  • You want to test website features or navigate multi-step workflows without manually clicking through each step
  • You need a browsing assistant that maintains context as you move between tabs and tasks. This makes it great for pulling context from niche internal tools, CRMs, or dashboards.

Summary

Each of these tools extends Claude's capabilities into the specific environments where you work:

ToolBest forWhere it runs
Claude.aiGeneral tasks, research, writing, analysis, file creationWeb, desktop, and mobile apps
Claude CodeSoftware development, codebase navigation, git workflowsTerminal/command line, IDE, or your browser
Claude CoworkComplex, multi-step tasks: research briefs, document creation, file organization, data analysisDesktop (plus web and mobile — on Pro and Max plans, and in beta on Team plans and on Enterprise plans where an admin has enabled it)
Claude TagTeam collaboration, meeting prep, quick answers in contextSlack workspace
Claude DesignUI prototypes, design exploration, design-system-aware mockupsAny conversation with Claude, plus claude.ai/design
Claude for Microsoft 365Editing in place and carrying context across documentsExcel, PowerPoint, Word, and Outlook sidebars
Claude in ChromeWeb research, email management, browser automationChrome browser sidebar

What's next

Wrap up with a short recap of this course and a quiz to earn your completion badge that you can share on LinkedIn, and with your team.