Loading

What is Claude?

Lesson 15 min
In this lessonBy the end, you’ll be able to
  • Explain what Claude is and the principles that guide its design
  • Describe Claude's core capabilities and how it differs from a simple chatbot
  • Identify the different ways to access Claude (web, desktop, and mobile)

Claude is more than a chatbot—it's an AI assistant designed to be your thinking partner. In this lesson you'll learn what makes Claude different from other AI tools and see how it can help with a wide variety of work tasks.

Key takeaways

  • Claude is an AI assistant for life and work: At a high level, Claude is guided by principles that help it avoid toxic or discriminatory outputs, avoid helping humans engage in illegal or unethical activities, and broadly behave as a safe and beneficial AI system. This approach, called Constitutional AI, means Claude is trained to align with human values and operate transparently.
  • Claude is more than a chatbot: Claude is capable of a wide variety of conversational and text processing tasks while maintaining a high degree of reliability and predictability, including summarization, search, creative and collaborative writing, Q&A, coding, and more. Think of Claude as a thinking partner who can help you tackle complex problems, and work through challenging situations, not just answer simple questions.
  • Claude is designed to be steerable and collaborative: Claude can take direction on personality, tone, and behavior, and customers report that Claude is much less likely to produce harmful outputs, easier to converse with, and more steerable—so you can get your desired output with less effort.
  • You can access Claude wherever you work: Claude apps are available to all plan types: Free, Pro, Max, Ultra, Team, and Enterprise. Your conversations, projects, memory, and preferences sync across all devices when you're signed in. Whether you're at your desk or on the go, Claude is available through web, desktop, and mobile apps.

Understanding Claude's capabilities

Claude can help with a wide range of tasks that go far beyond simple question-and-answer interactions to assistant-like partnership that can both automate and augment your work.

Loading

Here are a few things Claude excels at:

  • Writing and content creation: Claude can collaborate with you on social media posts, professional emails, and complex reports. Because Claude is trained to take direction on personality and tone, you can iterate together on structure and clarity until your voice comes through clearly.
  • Research and analysis: Claude helps you explore research angles, compile findings, and analyze data to surface meaningful insights. You can upload documents and Claude will help you make sense of complex information—this is enabled by Claude's large context window, which can ingest 200K+ tokens (about 500 pages of text or more), with up to 1M tokens available on Pro, Max, Ultra, Team, and Enterprise plans when using supported models. This allows Claude to consider extensive materials in a single conversation.
  • Coding assistance: Coding is one of Claude's greatest strengths. Claude's strong performance on real-world coding tasks means it can help you write, debug, and explain code across multiple programming languages.
  • Problem-solving and reasoning: Claude handles complex cognitive tasks, mathematical problems, strategic thinking and analysis, and research. Claude can respond near-instantly or take time to reason first — a capability called Thinking. When a problem calls for careful analysis, Claude can work through it step by step before it answers.
  • Learning new things: Whether you're learning a new skill, exploring unfamiliar domains, or working through complex challenges, Claude can adapt to your learning style and pace. You can also ask Claude to guide your reasoning process rather than provide answers, which helps develop critical thinking skills.

Get inspired on ways to use Claude in your specific function by exploring our use-case gallery. For a deeper dive into what AI can (and can't) do, see our AI Capabilities course.

Ways to access Claude

Claude is the intelligence—the AI assistant you're learning to work with throughout this course. That same intelligence is available across multiple interfaces, each suited to different types of tasks.

  • Claude.ai (and the associated mobile and desktop apps) are the primary way most people interact with Claude. Here, you can ask questions, brainstorm ideas, create and edit documents, and a lot more. Claude.ai is ideal for conversations, writing assistance, research, analysis, and creating files. This is our focus in this course.
  • Claude Code is an agentic coding tool that is designed for developers but can be used for all kinds of file manipulation on your desktop. Claude Code can directly edit files, run commands, and create commits.
  • Claude Tag brings Claude directly into Slack. You can chat with Claude in the AI assistant header from any channel or conversation, or by tagging Claude in threads. When you connect Slack to Claude, Claude searches your workspace's channels, direct messages, and shared files to find the context you need for better responses and research.
  • Claude Design turns ideas into working interfaces. Describe what you want — or start from a sketch or screenshot — and Claude builds an interactive prototype you can refine and hand off to your team. It works inside any conversation with Claude, and as a dedicated space at claude.ai/design.
  • Claude for Microsoft 365 brings Claude into Excel, PowerPoint, Word, and Outlook as a sidebar, so you can analyze, draft, and edit inside the document you already have open — and carry context from one app to the next.

This course will focus primarily on Claude.ai, but you can also check out Claude Code in Action for more information on using Claude in development workflows.

Lesson reflection

What tasks in your current work might benefit from having Claude as a thinking partner? Take a look at your calendar and identify a few tasks you might want to use Claude to support. (Once you've connected your calendar, you can ask Claude to do this for you. The "Connecting your tools" lesson covers how to set up connectors.)

What's next

In the next lesson, you'll learn how to navigate the Claude interface, start your first conversation, and understand the basics of how Claude responds to your messages.