Loading

Working with skills

Lesson 715 min
In this lessonBy the end, you’ll be able to
  • Explain what Skills are and how Claude uses them
  • Identify Anthropic's built-in Skills for document creation
  • Enable and manage Skills

What are Skills?

Skills are folders of instructions, scripts, and resources that Claude loads dynamically to improve performance on specialized tasks. Think of them as expertise packages—they teach Claude how to complete specific tasks in a repeatable way.

You've already seen Skills at work if you've used Claude to create Excel spreadsheets, PowerPoint presentations, Word documents, or PDFs. Those file creation capabilities are powered by Skills running behind the scenes. But Skills go far beyond document creation. Custom Skills can codify entire repeatable workflows — a quarterly variance analysis methodology, a brand voice review process, or a compliance checklist — so Claude follows the same rigorous steps every time.

Types of Skills

There are two categories of Skills you'll encounter:

  • Anthropic Skills are created and maintained by Anthropic. These include enhanced document creation capabilities for Excel, Word, PowerPoint, and PDF files. Claude invokes them automatically when relevant, so you don't need to do anything special to use them.
  • Custom Skills are ones you or your organization create for specialized workflows and domain-specific tasks. For example, you might create a skill that applies your company's brand guidelines to presentations, structures meeting notes in a specific format, or executes your organization's data analysis workflows.

Enabling Skills

Skills are available on all plans. To use Skills, you'll need to have Code execution and file creation enabled, since Skills require Claude's secure sandboxed computing environment to function.

Here's how to enable Skills on the web or in the desktop app:

  1. Click your name in the lower left corner, then go to Settings > Capabilities.
  2. Ensure that Code execution and file creation is toggled on. (On Team and Enterprise plans, you won't see this toggle, because an organization Owner controls it in Organization settings. Skip to step 3.)
  3. Open Customize > Skills from the left sidebar.
  4. Click a skill to open it, then use the switch at the top of its page to turn it on or off.

For Enterprise plans, organization Owners need to make sure both Code execution and Skills are enabled in Organization settings before individual members can access them.

For Team plans, this feature is enabled by default at the organization level.

Once enabled, you'll see available Skills listed under Customize > Skills, including Anthropic's built-in Skills and any custom Skills you've uploaded.

Using Skills in practice

The beauty of Skills is that you typically don't need to think about them—Claude handles skill selection automatically based on your request. Here are some examples of prompts that would invoke Skills:

  • “Create an Excel spreadsheet tracking monthly expenses with formulas for totals”
  • “Turn this meeting notes document into a PowerPoint presentation”
  • “Generate a PDF report summarizing this data”
  • “Build a financial model in Excel with scenario analysis”

When Claude uses a Skill, you'll see it mentioned in Claude's chain of thought as it works. The output will be a downloadable file you can save to your computer or directly to Google Drive. (If Claude Slides and Claude Docs are turned on for you, asking for a deck or a document can create an artifact instead — one you keep working on with Claude, then export when you're done. The "Creating with artifacts" lesson covers how the two differ.)

File execution

Claude works with you on slides, spreadsheets, and contract redlines

Loading

Claude works with you on slides, spreadsheets, and contract redlines

This lesson's video contains no spoken narration (screen demonstration with background audio only).

This same capability means that Claude can work with your actual files (within a contained environment) to create updated versions of your files (note: when you upload a file in Chat, Claude creates a new version rather than editing your original in place). Upload slides, spreadsheets, contracts, (or any .xlsx, .pptx, .docx, or .pdf files) and watch as Claude creates slides, performs analyses, and adds suggested edits. When Claude is done, you can download these files or open them in Drive.

Note: To use these capabilities you'll need to give Claude access to external data sources. Simply toggle Allow limited network access on when prompted:

Claude requesting permission to access external data, with the "Allow limited network access" toggle turned on

Security considerations

Because Skills can include executable code, it's important to use them thoughtfully:

  • Only install custom Skills from trusted sources
  • Anthropic's built-in Skills are tested and maintained by Anthropic
  • Custom Skills you upload aren't visible to colleagues until you share them
  • If you're installing a custom Skill from an external source, review its contents before use to understand what it does.

Creating custom skills

While Anthropic's built-in Skills cover common document creation tasks, the real power of Skills comes from creating your own. Custom Skills let you teach Claude your specific workflows, brand guidelines, and ways of working—so Claude can apply that knowledge automatically whenever it's relevant.

The easiest way to create a custom Skill is through conversation with Claude itself. You don't need to write code or manually create files—Claude handles the technical structure for you.

Here's how to create a Skill through conversation:

  1. Start a new chat and tell Claude what you want to create. For example: "I want to create a skill for writing quarterly business reviews" or "I need a skill that applies our brand guidelines to presentations."
  2. Answer Claude's questions. Claude will interview you about your workflow, asking things like: What should this skill do? What makes good output for this type of work? Can you give examples of when you'd use this skill?
  3. Upload reference materials if you have them. Templates, style guides, brand assets, or examples of work you're proud of all help Claude understand exactly what you're looking for.
  4. Save your skill. When finished, Claude generates a file containing your properly structured skill. Use Save skill on that file to add it to your Skills list, and it will be ready for Claude to use.

See your skills. Find the Customize tab in the left sidebar. There you can see all of the skills that are available to you and even edit the skills you use manually or by chatting with Claude.

Your custom Skill will appear in your Skills list alongside Anthropic's built-in Skills. From that point forward, Claude will automatically invoke it whenever you work on relevant tasks—no manual triggering needed. You can improve your skills with iteration — ask Claude to edit a skill and it will update the files for you.

Don't see your skill? Download the file Claude created and add it yourself: in Customize > Skills, click Add, then Upload skill.

Skills vs. Projects

You might be wondering—if both skills and projects can be used to give more context to Claude, when should I use each? Think of it this way: projects store knowledge, skills perform tasks.

Projects are knowledge hubs. They hold the reference materials Claude needs to understand your work—project specs, meeting notes, research documents. When you upload files to a project, Claude draws on that information across every conversation within that project.

Skills are procedural machines. They encode how Claude should execute a task—the specific steps, order of operations, and methodology you want followed every time. Skills shine when you have repeatable workflows you want Claude to run consistently.

The two features complement each other. A skill can reference knowledge stored in a project—your "customer call prep" skill might pull from customer profiles uploaded to a project's knowledge base. The project provides the what (information), the skill provides the how (process).

ProjectsSkills
PurposeStore knowledge Claude referencesDefine processes Claude executes
Best forLong-term context, reference materials, team collaborationRepeatable workflows, multi-step tasks, consistent methodology
ExampleCustomer hub, research buddy, feedback generatorProcess guidelines (like brand or legal), Blog drafting, PDF creation
PersistenceKnowledge available across all chats in the projectInstructions applied when the skill is invoked

Lesson reflection

Before moving on, consider:

  • What types of documents do you create regularly that could benefit from Claude's built-in Skills?
  • Are there repetitive workflows in your work that might be good candidates for custom Skills?
  • How might Skills change the way you think about document creation and data analysis?

What's next

In the next set of lessons, you'll start to expand Claude's reach with connectors. These powerful tools make information gathering seamless, and can give Claude the ability to perform actions right inside the tools where your work is happening.

For more information on Skills, including how to create your own custom Skills, visit the Anthropic Help Center.